# How Config works
Source: https://claude.com/docs/government/config/overview

Config levels in Claude for Government: how tenant, directory group, and organization settings combine, what locks do, and when changes reach members.

> **Who this is for:** Tenant administrators and organization owners who set product behavior for the people they manage.

The Config page is where you set product behavior, such as session limits, which products members get, and telemetry, for the people you manage. To open it, go to **Settings > Config** in the admin portal. The same page appears at both the tenant and the organization level, with the same list of settings. For the settings themselves, see [Available settings](/docs/government/config/settings).

<video aria-label="Video walkthrough: Config essentials" />

Video: Config essentials (1 min 44 s). Narrated with an AI-generated voice, with on-screen captions.

[Transcript](/docs/government/video-walkthroughs#config-essentials)

## How settings are applied

Each setting is resolved through a chain of levels, and a value set at any level becomes the starting point for the levels below it:

1. The Anthropic default
2. Your tenant
3. [Tenant-wide group settings](#group-specific-settings)
4. The organization
5. [Organization group settings](#group-specific-settings)

Expand a setting to see its chain view, which shows the value in effect and where it came from. Settings that may contain secrets, such as telemetry headers, are never echoed back in the chain view. You see that a value is set, but not what it is.

### Setting kinds

Each setting has a fixed kind, which decides how its values combine across the chain:

* A **simple value** is replaced at each level, and the most specific level that set it wins. Most settings work this way, including lists of values such as network hosts, where a lower level's list replaces the one above it.
* A **restriction** is a limit that each level below the tenant can tighten but not loosen from what the levels above it set. The tightest of those values takes effect, except that values set below a [lock](#locks) don't apply. For example, if the tenant sets a session idle timeout of 30 minutes, an organization can set 15, but a value of 60 has no effect.
* A **collection** accumulates entries from each level. Connectors and plugins work this way.
* A **product switch**, such as **Claude Desktop**, turns a whole product on or off. Once an administrator turns the product off at any level that applies to a person, turning it on at a lower level has no effect.

### Locks

A **lock** prevents levels below from changing a setting. To lock a setting on the tenant Config page or at either group level, expand it, choose **Must use this value**, and save. Levels below then see it marked **Locked by** your level and can't change it. Any value a lower level had previously set is ignored while your lock is in place, and it comes back into effect if you later remove the lock. Settings that [only a tenant administrator can set](#what-differs-between-the-tenant-and-organization-levels) don't need a lock.

How far a lock reaches depends on where you set it:

* **On the tenant Config page**, the lock reaches everyone in the tenant. The setting becomes read-only for every organization and at both group levels.
* **On a tenant-wide group setting**, the lock reaches the people that group's settings apply to. They get the locked value even if their organization has set a different one, and organizations cannot set their own value for that group while the lock is in place. Other people in those organizations are not affected.
* **On an organization group setting**, the lock reaches the people that group's settings apply to. Only the [**Allowed connectors**](/docs/government/config/settings#member-added-connectors), **Approved plugin sources**, and **Blocked plugin sources** lists can be locked there.

A group lock does not keep anyone on that group's settings. If someone in the group also belongs to a higher-priority group that has any configuration, that group's settings apply to them instead and the lock does not, as described under [When someone belongs to more than one group](#when-someone-belongs-to-more-than-one-group).

**Locked by Anthropic** means the lock was applied by Anthropic at the application level rather than by your own tenant. It appears on features that are not available in Claude for Government, and only Anthropic can change or unlock those settings.

## Group-specific settings

In addition to setting values for your whole tenant or organization, you can set values for the members of a directory group. A directory group is a group that your identity provider has pushed to Claude for Government over SCIM, as described on the [Identity and access](/docs/government/tenant-admin/identity-and-access) page.

A group's settings can be tenant-wide or scoped to one organization:

* **Tenant-wide group settings** sit between the tenant and the organization in the chain. Tenant administrators manage these.
* **Organization group settings** apply only to people who are members of both the group and the organization. Organization owners manage these for their own organization.

To edit settings for a group, choose the group in the scope bar on the Config page, which says whose settings you are editing. Groups appear there once your directory has pushed them. To add connectors for a group's members, see [Who receives a connector](/docs/government/connectors/overview#who-receives-a-connector).

> [!NOTE]
>
> The **Organization instructions**, **Organization Analytics connector**, **Analytics API**, and **Tenant usage keys** settings can be set at the tenant and organization levels, but not at either group level. Settings that [only a tenant administrator can set](#what-differs-between-the-tenant-and-organization-levels) can't be set for a group.

### Turn a feature on for one group

How you give a feature to one group and nobody else depends on the setting:

* **A simple value, such as Code in Claude Desktop**: turn the feature off on the organization's Config page, then choose the group in the scope bar on that page and turn it on.
* **A product switch that is off until a level turns it on, such as Claude Code**: leave it unset for the tenant and the organization, and turn it on for the group. An off saved at the tenant or the organization takes priority over the group's on, so [reset](#working-with-the-list) it there first.

To do this for every organization at once, make the same changes on the tenant Config page and choose **Must use this value** for the group, so that an organization's own value can't override it. You can't also lock the feature off for everyone else, because that lock would apply to the group too. An organization can still turn it on for its own members.

### When someone belongs to more than one group

Only one group's settings apply to any given person. When someone is a member of more than one group, the settings from their highest-priority group that has any configuration are used, and the other groups are ignored for that person. A group has configuration for a person once any setting is set or locked for it, either as a tenant-wide group setting or as an organization group setting in that person's organization.

When a higher-priority group gains configuration for someone, it takes the place of the lower-priority group that applied to them before, and the lower-priority group's settings, including locked ones, stop applying to them. Removing a group's last setting, changing the priority order, or changing someone's group memberships in your identity provider can change which group applies to a person in the same way.

A tenant administrator sets the priority order on the [Identity and access](/docs/government/tenant-admin/identity-and-access#directory-groups) page. It cannot be reordered at the organization level.

## What differs between the tenant and organization levels

Almost all settings can be set at either level, with these differences:

* **Some settings can be set only by a tenant administrator.** [Let organizations manage their own seat tiers](/docs/government/config/settings#let-organizations-manage-their-own-seat-tiers) and [Compliance API](/docs/government/config/settings#compliance-api) appear on both pages, but are always read-only at the organization level.
* **Tenant administrators can open any organization's Config page** and act on that organization's behalf, as described under [Config at the tenant level](/docs/government/tenant-admin/configuration). Organization owners see only [their own organization](/docs/government/org-admin/configuration).

## When changes take effect

Settings that govern the admin portal apply immediately. Settings that govern the Claude applications themselves are delivered to each member's application the next time it [refreshes its configuration](/docs/government/deploy-desktop/configure#things-to-know). You do not need to push anything.

Most changes take effect when the member restarts the application. Claude Desktop prompts for that restart, and requires it once the [Restart deadline for configuration changes](/docs/government/config/settings#restart-deadline-for-configuration-changes) has passed. On Claude Desktop 2.2553.0 and later, a few settings take effect in a running application without a restart, such as the **Claude Desktop banner**. The Claude Code command-line tool applies its settings [at startup and on an hourly poll](https://code.claude.com/docs/en/claude-apps-gateway#whats-enforced-on-developers).

Changes to the session limits reach members as follows:

* **Session idle timeout**: A shorter session idle timeout applies to new sign-ins immediately. Members who are already signed in move to it within the timeout period their session already had.
* **Maximum session length**: Raising or removing the maximum session length applies to new sign-ins only. Lowering the maximum session length, or setting one for the first time, also reaches members who are already signed in, taking up to one idle timeout period to do so.

## Working with the list

To remove your value and return to whatever the level above provides, expand the setting, select **Reset to default**, and save. Values set at other levels are unaffected and remain in effect once yours is gone.

### Previewing impact

On the tenant Config page, change a setting and select **Preview impact** before you save to see what each organization has now and what it would get. Preview isn't available for settings whose values are hidden for security reasons (for example, settings that can contain authorization tokens).

### Comparing settings across levels

On the Config page, select **Compare config across levels** to see every setting side by side across the full chain.

Type a name into the search box above the table to see what settings apply to that person. Select a row to see how its final value was reached.