# Manage plugins and connectors
Source: https://claude.com/docs/government/config/plugins-and-connectors

Upload plugins and skills in Claude for Government: archive rules, size limits, the Runs code marker, install behavior, updates, and removal.

> **Who this is for:** Tenant administrators and organization owners who deliver plugins and connectors to the members they manage.

You add plugins and skills on the **Plugins** card and connectors on the **Connectors** card, under **Settings > Config** in the admin portal. The cards themselves are listed under [Integrations](/docs/government/config/settings#integrations) in Available settings.

## Plugins versus connectors

A connector gives Claude access to another service, such as a search tool your agency runs. For adding a connector, see [Connectors](/docs/government/connectors/overview), and for what its tool policy means for members, see [Tool policy](/docs/government/connectors/overview#tool-policy).

A plugin is a package that changes how Claude works. It can add skills, slash commands, and sub-agents, and it can carry [hooks](https://code.claude.com/docs/en/hooks), which a plugin author sets to run automatically at defined points during a session, such as a command that runs when a session starts. Its hooks run on the member's machine. A plugin can also declare MCP servers of its own, and [Plugins that run code](#plugins-that-run-code) describes how they behave.

## Plugin archive formats

On the **Config** page, open the **Plugins** card, click **Add plugins**, and drop the file. The preview shows the plugin's name, version, description, and any [**Runs code**](#plugins-that-run-code) marker. For a skill or a single plugin package, choose its [install behavior](#install-behavior) and click **Add plugin**. Added plugins are saved at once.

The **Plugins** card accepts a single `.zip` or `.skill` file. The file can be [one skill](#distribute-skills), one plugin package, or a marketplace archive that holds several plugins, such as the downloaded ZIP of a repository that publishes a set of plugins. A skill or a single plugin package can be up to 10 MB, and a marketplace archive can be up to 15 MB. A plugin package can hold up to 50 MB of uncompressed content, whether you upload it on its own or inside a marketplace archive.

From a marketplace archive you select which plugins to add:

* **Plugins hosted elsewhere**: Only plugins whose files are packaged inside the archive are added, so an entry in the marketplace listing that points to a plugin hosted elsewhere is skipped.
* **Layout**: In a marketplace archive, each plugin sits in its own subdirectory, and the marketplace listing points at those subdirectories. A listing entry whose source is the archive root itself, `./`, is not supported and adds nothing, so for a repository laid out as a single plugin with its own marketplace file, remove the marketplace file and upload it as one plugin.

### What a plugin archive can contain

A plugin package is laid out around a manifest at `.claude-plugin/plugin.json`. The [plugins reference](https://code.claude.com/docs/en/plugins-reference) describes the general plugin format. Claude for Government accepts the narrower set described here, so a package that follows only the general reference can be rejected.

* **Manifest**: The manifest is a JSON object, saved as UTF-8 without a byte-order mark. `name` and `version` are required. `name` becomes the plugin's identity everywhere it appears, in lowercase letters, digits, hyphens, and underscores, up to 64 characters and starting with a letter or digit. Add a short `description`.
* **Folders**: Content sits in a fixed set of folders, all lowercase and case-sensitive: `skills/`, `commands/`, `agents/`, `hooks/`, and `monitors/`, plus `.claude-plugin/` for the manifest and an optional `icon.png`. `commands/` and `agents/` take `.md` files, `hooks/` and `monitors/` take `.json` files, and `skills/` takes text files in these formats: `.md`, `.txt`, `.json`, `.yaml`, `.yml`, `.csv`.
* **Other files**: The root can also hold files such as `README.md`, `LICENSE`, and `CONNECTORS.md`. Other text files in those formats, at the root or in folders of your own, are accepted. Any other file type, anywhere in the package, is rejected.
* **Text only**: Apart from the optional icon, everything in a package must be text in UTF-8.
* **Names**: File and folder names must be ASCII. Nothing in the package may start with a dot apart from `.claude-plugin/` and a root `.mcp.json`: repository files such as `.github/` or `.gitattributes` must be left out, while `.gitignore`, `.DS_Store`, and Apple's `__MACOSX/` folders are dropped for you.
* **Zip paths**: Paths inside the zip must use forward slashes. File Explorer's **Compress to ZIP file** writes them, while Windows PowerShell 5.1's `Compress-Archive` can write backslash paths, which the upload rejects. A zip that wraps everything in one top folder, which is what zipping the plugin folder or downloading a repository as a ZIP produces, works, as long as the plugin holds no other dot-prefixed files.

### Distribute skills

To distribute one skill, go to **Settings > Config**, open the **Plugins** card, click **Add plugins**, and drop the skill's `.skill` file or a zip of its folder. In the preview, choose an [install behavior](#install-behavior) and click **Add plugin**. Claude for Government adds the skill as a plugin with the `name` from its `SKILL.md`.

When you add a skill on its own, the upload rejects content such as the following, and the **Add plugins** dialog says what to change:

* Files outside a plugin package's [accepted text formats](#what-a-plugin-archive-can-contain), such as `.py` or `.sh` scripts
* [Frontmatter fields](https://code.claude.com/docs/en/skills#frontmatter-reference) such as `hooks` and `allowed-tools`
* [`!` commands](https://code.claude.com/docs/en/skills#inject-dynamic-context) in `SKILL.md`

To change a `.skill` file, unzip it, edit the files, and zip the folder that holds `SKILL.md`.

For a plugin package, the upload checks packaging, not skill content. Read each skill before you add it, on its own or in a plugin.

To distribute several skills together, bundle them in a plugin. The smallest valid package is the manifest plus your skill folder under `skills/`:

```text theme={null}
acme-skills.zip
├── .claude-plugin/
│   └── plugin.json
└── skills/
    └── brand-guidelines/
        ├── SKILL.md
        └── palette.csv
```

Here `plugin.json` can be `{"name": "acme-skills", "version": "1.0.0", "description": "Agency writing skills"}`. Inside `skills/`, each skill is one folder holding a `SKILL.md` whose frontmatter carries a `description` and a `name` that matches the folder name, with any reference files beside it. The [skill authoring guide](/docs/skills/how-to) covers the format, but an upload that contains the scripts or binary assets it describes is rejected. [What a plugin archive can contain](#what-a-plugin-archive-can-contain) has the full rules.

After [adding a skill or plugin](#plugin-archive-formats), open Claude Desktop as a member. If you chose [**Members choose**](#install-behavior), install the plugin that holds the skill. Then give Claude a task that the skill should match, and confirm that Claude uses the skill.

## Plugins that run code

A **Runs code** marker in the upload preview warns that the plugin can run code on the member's machine, for example through hooks or an MCP server. You confirm that you trust a marked package before it is added, and for a marketplace archive one confirmation covers every marked plugin in the batch. After you add it, the plugin's row on the **Plugins** card keeps the marker. You are responsible for the plugins you distribute to members, so read each plugin's contents before you upload it, marked or not.

Claude Desktop can run a local MCP server that the plugin declares on the member's machine, or connect to a remote one. If the server does not start or connect, check [**Let members add their own connectors**](/docs/government/config/settings#let-members-add-their-own-connectors), [**Member-added connectors**](/docs/government/config/settings#member-added-connectors), and [**Blocked connectors**](/docs/government/config/settings#blocked-connectors).

## Install behavior

Each plugin on the **Plugins** card has an install behavior. To change it, set it on the plugin's row and save the change. **Auto-install** installs the plugin on every member's Claude Desktop without the member doing anything. **Members choose** offers the plugin to members, who install it themselves from their organization's plugins in Claude Desktop, as described in [Plugins in Claude Desktop](/docs/government/desktop/plugins). Plugins you add from a marketplace archive start as **Members choose**.

Claude Desktop syncs your organization's plugin list when it starts and periodically while it runs, so you do not need to push anything. A member can remove a plugin you installed automatically, and it stays removed on the device where they removed it.

**Let members add plugin marketplaces** and **Let members add their own plugins** control whether members can also add plugins of their own, as described under [Integrations](/docs/government/config/settings#member-added-plugins-and-marketplaces) in Available settings. Both are off by default. Plugins that members add are separate from the ones you add and do not appear on the **Plugins** card.

## Where plugins are added

Plugins are added at the tenant or organization level. Plugins the tenant adds flow to every organization and appear on each organization's **Plugins** card under **From levels above**. A plugin an organization adds with the same name takes priority over the tenant's for that organization's members.

A tenant administrator can lock the plugin list, under **Advanced: raw configuration** on the card, which makes it read-only for organizations, following the lock behavior in [How Config works](/docs/government/config/overview#locks).

## Update or remove a plugin

A plugin stays at the version you last uploaded.

To update a plugin, go to **Settings > Config**, open the **Plugins** card, click **Add plugins**, and upload the new version's archive. An archive whose manifest `name` matches a plugin you already added replaces that plugin, whatever the two versions say, and members who have the plugin receive the new version automatically. Give each upload a new `version`, so that older Claude Desktop versions pick it up. To refresh the plugins you added from a marketplace archive, upload a new version of it with the same **Tag**, which the preview fills in from the marketplace's name. Plugins under that tag that the new archive lacks are removed unless you choose in the preview to keep them.

To update a skill that you added on its own, [upload the changed file](#distribute-skills) with the same `name` in `SKILL.md`. The upload replaces the plugin that holds the skill and sets a new version for you.

To remove a plugin, click its remove icon and save the change. Claude for Government stops delivering the plugin, and Claude Desktop removes it for members who have it the next time it [syncs your organization's plugin list](#install-behavior). After that sync, a new chat, task, or Code session cannot use the plugin. To stop it in one that is already open, have the member fully quit and reopen Claude Desktop. Claude Desktop versions earlier than 1.46388.1 keep the plugin, hooks included, until the member removes it.