# Available settings
Source: https://claude.com/docs/government/config/settings

Config page settings in Claude for Government, such as session timeouts, network and folder access, tool approvals, connectors, plugins, telemetry, and updates.

> **Who this is for:** Tenant administrators and organization owners who set product behavior for the people they manage.

Find each setting on the **Config** page in the admin portal under its category in that page's sidebar. Each setting can be set at both the tenant and organization level unless noted otherwise. To set a value for a directory group, see [Group-specific settings](/docs/government/config/overview#group-specific-settings). For how the levels combine, what locking does, when a change reaches members, and how to compare and preview, see [How Config works](/docs/government/config/overview).

Where **Applies to** gives a version, earlier versions ignore the setting. The **Config** page can show settings that are not listed here.

## Product availability

| Setting | What it does | Default | Applies to |
| - | - | - | - |
| **Claude Desktop** | Makes Claude Desktop available. | On | Claude Desktop |
| **Claude Desktop home** | Chooses what members see in Claude Desktop: **Standard** (Chat and Cowork combined), **Simple** (Chat), **Chat only** (Chat without Advanced file analysis), or **Off** (Code only). **Separate settings** leaves it to the Chat, file analysis, and Cowork switches. Any other choice your agency makes overrides them, unless a level above has locked one. | Set by Anthropic | Claude Desktop 1.52386.0 or later |
| **Chat in Claude Desktop** | Lets members chat with Claude in Claude Desktop, for quick questions and drafting. Without Chat, members cannot open their existing chats. [One exception applies](#members-with-cowork). | On | Claude Desktop |
| **Advanced file analysis in Chat** | Lets Claude run code in a sandbox for data analysis in Chat. Only takes effect where **Shell commands** and **Chat in Claude Desktop** are both on. Without this setting, Claude cannot read Word, Excel, or PowerPoint files that members attach in Chat or keep in a skill. [One exception applies](#members-with-cowork). | On | Claude Desktop |
| **Cowork in Claude Desktop** | Lets members give Claude longer tasks, such as research, analysis, and drafting documents, which it works through on its own in Claude Desktop. Without Cowork, members cannot continue their Cowork tasks. Claude Desktop versions earlier than 1.30096.1 can still show Cowork while it is off, but do not run its tasks. | On | Claude Desktop |
| **Code in Claude Desktop** | Lets members use Claude Code inside Claude Desktop to write and run code. Without Code, members cannot continue their existing Code sessions. | On | Claude Desktop |
| **Scheduled tasks** | Lets members set up [tasks that Claude runs on a schedule](/docs/third-party/claude-desktop/configuration#scheduledtasksenabled). Turning it off also turns off scheduling in Claude Code, such as `/loop`. | On | Claude Desktop 2.110.0 or later, Claude Code |
| **Artifact types > Design** (beta) | Lets members ask Claude for [a design](/docs/government/desktop/design-and-slides), such as a mockup, poster, or web page, and edit it with Claude. While it is off, members cannot start new designs. Turning it off does not delete the designs they have. | Off | Claude Desktop 6.6395.0 or later |
| **Artifact types > Slides** (beta) | Lets members ask Claude for [a slide deck](/docs/government/desktop/design-and-slides) and edit it with Claude. While it is off, members cannot start new decks. Turning it off does not delete the decks they have. | Off | Claude Desktop 6.6395.0 or later |
| **Export and import between computers** | Lets members [export their Claude Desktop data to a zip file and import it on another computer](/docs/government/desktop/import#move-your-data-to-another-computer). The zip file [isn't encrypted](/docs/government/security/security-and-data-handling#can-users-export-their-data-to-another-device). | Off | Claude Desktop 6.6395.0 or later |
| **Inline visualizations** | Lets Claude draw interactive charts, diagrams, and question forms in its replies, without asking first. The drawings run on the member's computer, can include links, and have no network access by default. At most, they can reach [cdnjs, jsDelivr, unpkg, esm.sh, and Google Fonts](/docs/third-party/claude-desktop/telemetry#drawings-and-charts-in-conversations), each only if [**Allowed network hosts**](#allowed-network-hosts) allows it. | Off | Claude Desktop 19.9903.0 or later |
| **Claude Code** | Makes the [Claude Code command-line tool](/docs/government/deploy-claude-code/configure) available. | Off | Claude Code |
| **Claude for Microsoft 365** | Makes [Claude for Microsoft 365](/docs/government/deploy-microsoft-365/configure), the add-in for Excel, Word, and PowerPoint, available. | Off | Claude for Microsoft 365 |

Turning off **Claude Desktop**, **Claude Code**, or **Claude for Microsoft 365** stops the members the setting applies to from using that application. An organization cannot turn on a product that the tenant has turned off. These switches turn applications off, not accounts, and are not a security boundary: to cut one member off from everything at once, deactivate their account (see [Deactivated users](/docs/government/org-admin/users#deactivated-users)).

From November 10, 2026, members whose settings give them Cowork get the [**Standard** home](/docs/third-party/claude-desktop/unified-claude#what-users-see-with-unified-claude) in Claude Desktop 4.29.0 or later: turning off Chat or Advanced file analysis has no effect for them. To change the home, use the **Config** page, not `desktopHome` in a device management profile.

What these pages and the **Config** page call Cowork, Claude Desktop 19.28495.0 or later calls tasks.

### Turn on export and import between computers

<video aria-label="Video walkthrough: Export and import between computers" />

Video: Export and import between computers (1 min 31 s). Narrated with an AI-generated voice, with on-screen captions.

[Transcript](/docs/government/video-walkthroughs#export-and-import-between-computers)

To let members [move their Claude Desktop data to another computer](/docs/government/desktop/import#move-your-data-to-another-computer), go to **Settings > Config > Product availability** in the admin portal, expand [**Export and import between computers**](#export-and-import-between-computers), turn on its switch, and click **Save changes**.

## Sessions and access

| Setting | What it does | Default | Applies to |
| - | - | - | - |
| **Session idle timeout** | How long a member can stay inactive before being signed out, from 15 to 40,320 minutes (28 days). An organization or group can only shorten the tenant's value, or the default when the tenant has none. Tenants that were using the earlier 24-hour default kept it as a saved value of 1,440 minutes. | 720 minutes (12 hours) | All products |
| **Maximum session length** | The longest a member can stay signed in, even while active, before they have to sign in again, from 60 to 525,600 minutes (365 days). Each level can set or shorten the maximum but not lengthen it past what the level above allows. | No maximum | All products |
| [**Allowed network hosts**](#allowed-network-hosts) | A list of hostnames that tools may reach, for example to install packages or fetch web pages. | **None listed** | Claude Desktop, Claude Code |
| **IPv6 in the sandbox** | Lets tools in the sandbox [reach IPv6-only hosts](/docs/third-party/claude-desktop/configuration#workspacevmipv6enabled) through the computer's own IPv6 connection. **Allowed network hosts** still applies. | Off | Claude Desktop 1.52386.0 or later on macOS and Windows |
| [**Allowed workspace folders**](#allowed-workspace-folders) | Which folders members can pick as a project folder in Claude Desktop. | **Any folder** | Claude Desktop |
| **Block reads outside workspace folders** | Stops Claude's file tools in Code sessions in Claude Desktop from reading files outside the session's project folder and any folders listed in **Allowed workspace folders**. Its effect on the shell commands Claude runs [differs by operating system](/docs/third-party/claude-desktop/code-sandbox#where-the-sandbox-runs). | Off | Claude Desktop 1.46388.1 or later |
| **Attach files to chat**, on the **Microsoft 365 features** card | Lets members attach files to chat by picking, dragging, or pasting them. | On | Claude for Microsoft 365 |
| **Accept all edits**, on the **Microsoft 365 features** card | Lets members switch to **Accept all edits**, where Claude makes most edits to the open file without asking. Turning it off also turns off **Skip all permissions**. | On | Claude for Microsoft 365 |
| **File access rules (Microsoft 365)** | Rules that block Claude on files with chosen Microsoft Purview sensitivity labels, or block attaching them. On a blocked file, members see "Claude is unavailable for this document". A rule can **Block** matching files or **Allow only matching files**. If the add-in cannot read a file's label, the file counts as blocked for every feature that has a rule covering it. | None | Claude for Microsoft 365 |
| **Request headers (Claude for Microsoft 365)** | Extra headers Claude for Microsoft 365 sends with each request to Claude. Each member's add-in receives them. Headers are hidden after you save them. | None | Claude for Microsoft 365 |

**Maximum session length** always counts from when the member originally signed in, so a session that is already older than the new maximum ends when it [picks up the change](/docs/government/config/overview#when-changes-take-effect) and the member is prompted to sign in again. Your identity provider decides whether that sign-in asks the member to authenticate again or passes them straight through.

If members are asked to sign in more often than you intend, check which level set their **Session idle timeout** and **Maximum session length**. On the **Config** page, select [**Compare config across levels**](/docs/government/config/overview#comparing-settings-across-levels) and choose a member to see each level's value and the one that applies to them. [How long sessions last](/docs/government/account/sessions#how-long-sessions-last) lists other reasons members are asked to sign in.

### Allowed network hosts

The list covers [web fetch and shell commands](/docs/third-party/claude-desktop/configuration#allowedegresshosts) in Chat and Cowork, [inline visualizations](#inline-visualizations), the [sandboxed shell commands](/docs/government/security/security-and-data-handling#code-in-claude-desktop) of Code sessions on macOS and Linux, and those of the Claude Code command-line tool while [**Shell command sandbox**](#shell-command-sandbox) is **On**. Web search, connectors, and the app's own connections do not use this list.

On Claude Desktop 6.6395.0 or later, the list also limits the Code tab's preview: once your agency has saved a list at any level that applies to a member, even an empty list, previewed pages load content only from the listed hosts and `localhost`. To see whether a saved list applies to a member, look up the member in [**Compare config across levels**](/docs/government/config/overview#comparing-settings-across-levels) and select **Final only**. **Set by** reads **Anthropic default** when your agency has saved no list for them.

Entries are hostnames or wildcard patterns such as `*.example.com`, not IP addresses or ports, and match by name, not by the address a name resolves to. Claude Desktop ignores a name with no dot, such as `intranet`, and a wildcard for a top-level domain, such as `*.gov`, so list each full domain name and its subdomains, as in `example.gov` and `*.example.gov`. The list holds up to 200 entries, including each hostname that **Add package registries** adds. **Allow all** adds `*`, which allows every host. On macOS and Linux, Claude Desktop then does not turn on the [sandbox](/docs/government/security/security-and-data-handling#code-in-claude-desktop) for shell commands in Code sessions while [**Allowed workspace folders**](#allowed-workspace-folders) is **Any folder**, its default.

### Allowed workspace folders

Check **Block all workspace folders** to allow none, in which case Claude can still work in Chat and Cowork in folders it creates inside its own sandbox. Subfolders of a listed folder are included. The setting does not stop the shell commands Claude runs in a Code session from reading files elsewhere on the device, and [Code in Claude Desktop](/docs/government/security/security-and-data-handling#code-in-claude-desktop) describes what confines those commands on each operating system.

* **Windows and Mac**: a list with only Windows entries leaves Mac users with no allowed folder, so include a Mac path as well, or one that starts with `~`, which stands for each member's home folder on both Windows and Mac.
* **Synced folders**: on Windows, `~/Documents` refers to the local Documents folder in the user profile, not one redirected to OneDrive. For that one, use [a variable](/docs/third-party/claude-desktop/configuration#allowedworkspacefolders) such as `%OneDriveCommercial%` or `%OneDrive%`. For Code sessions and other work that creates many files, consider listing a local folder that is not synced, such as `~/ClaudeWork`.

## Claude Code

Claude for Government delivers these settings to the command-line tool after a member signs in, and in Claude Desktop 2.9939.2 or later they can also reach Code sessions. While Claude Code is in [early access](/docs/government/deploy-claude-code/configure), the section appears once your agency has access.

| Setting | What it does | Default | Applies to |
| - | - | - | - |
| **Blocked shell commands** | Command names, such as `curl` or `ssh`, that Claude Code applies as [deny rules](https://code.claude.com/docs/en/permissions#bash) for its Bash and PowerShell tools. | None blocked | Claude Code |
| **Managed hooks** | [Hooks](https://code.claude.com/docs/en/hooks) that run in every member's Claude Code sessions, such as a command that writes an audit record after a tool use. | None | Claude Code |
| **Member-added hooks** | Whether hooks and custom status lines that members set up in their own or their projects' settings run as well. Managed hooks still run, and in Claude Desktop so do hooks inside plugins. | **Blocked** | Claude Code |
| **Plugin sources** | Which [marketplaces](https://code.claude.com/docs/en/plugins/org#restrict-what-users-can-install) members can install Claude Code plugins from, one of **None**, **Approved sources only** with an **Approved plugin sources** list, or **Any source** with a **Blocked plugin sources** list. | **None** | Claude Code |
| **Sideloaded plugins** | Whether members can load plugins, agents, or connector files with a command-line flag. | **Blocked** | Claude Code command-line tool |
| **Minimum Claude Code version** | Claude Code below this version does not start and tells the member to update. | No minimum | Claude Code |
| **Maximum Claude Code version** | Claude Code above this version does not start. | No maximum | Claude Code command-line tool |
| **Opening from the browser** | Whether Claude Code sets itself up to open from links in web pages and editors, with a prompt filled in. | **Blocked** | Claude Code |
| **Shell command sandbox** | Turns [Claude Code's sandbox](/docs/government/security/security-and-data-handling#code-in-claude-desktop) on or off. **On** takes effect in the command-line tool on macOS, Linux, and WSL devices that can run the sandbox, and holds sandboxed shell commands to [**Allowed network hosts**](#allowed-network-hosts). On a device that cannot run the sandbox, shell commands can run outside it. | **Left to the device** | Claude Code |

Two switches under [Integrations](#integrations) narrow **Any source**: while **Let members add plugin marketplaces** is off, members install only from marketplaces the **Approved plugin sources** list allows, and while **Let members add their own plugins** is off, they cannot add their own marketplace from a file or folder on their machine.

Settings in other categories govern Claude Code too, such as **Scheduled tasks** under [Product availability](#product-availability) and **Member-added connectors** under [Integrations](#integrations).

## Claude behavior

| Setting | What it does | Default | Applies to |
| - | - | - | - |
| **Organization instructions** | Instructions Claude follows for everyone in your organization, in every product. | None | All products |

Organization instructions guide how Claude responds, and they are not an enforced restriction. Members do not see the instructions in their applications. Instructions set at the organization level replace the tenant's instructions for that organization rather than adding to them. A change takes effect from each member's next message.

## Appearance

| Setting | What it does | Default | Applies to |
| - | - | - | - |
| **Claude Desktop banner** | A persistent banner shown at the top of Claude Desktop. | Off | Claude Desktop |
| **Show the Claude for Government Web import banner** | Shows a banner on Claude Desktop's home screen inviting members to [import their conversations and projects from Claude for Government Web](/docs/government/desktop/import). Members see the banner only in organizations where Anthropic has enabled the import. | Off | Claude Desktop 2.9939.2 or later |

The system-use notification shown at sign-in is separate from the **Claude Desktop banner**. It is fixed text and cannot be edited.

## Integrations

The tool and connector cards and related settings cover connectors, plugins, and the tools Claude can use.

| Setting | What it does | Default | Applies to |
| - | - | - | - |
| **Web search** | Lets Claude search the web. Turning it on asks you to acknowledge a short description of [how search works](/docs/government/security/security-and-data-handling#web-search-and-web-fetch). | Off | Claude Desktop, Claude Code |
| **Require approval for each search** | Requires approval each time Claude uses web search. When this is off, each member chooses whether to approve each search or allow searches automatically. | On | Claude Desktop, Claude Code |
| **Microsoft 365** | The Microsoft 365 connector, which is separate from the Claude for Microsoft 365 add-in, lets members reach [your agency's Microsoft 365 content](/docs/government/connectors/microsoft-365), including SharePoint, OneDrive, Outlook, and Teams, from Claude Desktop. Each member signs in with their own Microsoft account. | Off until you enter a **Tenant ID** and **Client ID** | Claude Desktop |
| **Connectors** | [Connectors](/docs/government/connectors/overview) that let Claude reach your systems. Each is defined once and applied to the products you choose. | None | All products |
| **Member-added connectors**, on the **Connectors** card | Which other connectors members can use in Claude Code, beyond web search and the ones you add: **None**, **Only these** with an **Allowed connectors** list, or **Any connector**. | **None** | Claude Code, Claude Desktop 2.2553.0 or later |
| **Blocked connectors**, under **Any connector** | Connectors to block in Claude Code. Entries by server URL also apply to plugins' servers in Claude Desktop. An entry by **Server name** matches [the name a connector is given](https://code.claude.com/docs/en/managed-mcp#how-servername-entries-match), not the server it reaches. | None | Claude Code, Claude Desktop 2.16120.0 or later |
| **Plugins** | [Plugin packages](/docs/government/config/plugins-and-connectors) you upload and deliver to members in Claude Desktop. | None | Claude Desktop |
| **Let members add plugin marketplaces** | Lets members add plugin marketplaces and install plugins from them. While it is off, it also narrows [**Plugin sources**](#plugin-sources) in Claude Code. Marketplaces that members added earlier are hidden while it is off, which needs Claude Desktop 2.16120.0 or later. | Off | Claude Desktop 1.37937.0 or later, Claude Code |
| **Let members add their own plugins** | Lets members upload plugin files or have Claude create a plugin for them. While it is off, it also narrows [**Plugin sources**](#plugin-sources) in Claude Code. Plugins that members uploaded or created earlier stay installed. | Off | Claude Desktop 1.37937.0 or later, Claude Code |
| **Let members add their own connectors** | Lets members add connectors of their own in Claude Desktop, as local MCP servers under **Settings**, then **Developer**. While the switch is off, Claude Desktop ignores connectors that members already added under **Developer**. | Off | Claude Desktop |
| **Let members create skills** | Lets members [create or upload skills](/docs/third-party/claude-desktop/configuration#skillcreationenabled) of their own. In Claude Desktop they use [**Create a plugin** and **Upload plugin**](/docs/government/desktop/skills#create-and-manage-skills), which add only skills while **Let members add their own plugins** is off. Skills that members already made keep working. | On | Claude Desktop 1.25927.0 or later, Claude for Microsoft 365 |
| **Web fetch** | Lets Claude fetch web pages. See [**Allowed network hosts**](#allowed-network-hosts). | On | Claude Desktop, Claude Code |
| **Require approval for each fetch** | Requires approval each time Claude uses web fetch. When this is off, fetches in Chat and Cowork run without asking, and Code sessions follow [Claude Code's usual permission rules](https://code.claude.com/docs/en/permissions). On Claude Desktop 5.11492.0 or later, members can still [set **Web fetch** to Always ask or Blocked for themselves](/docs/third-party/claude-desktop/web-tools#user-settings-for-web-tools). | Off | Claude Desktop, Claude Code |
| **Shell commands** | Lets Claude run shell commands during tasks. Turning this off also turns off **Advanced file analysis in Chat**. | On | Claude Desktop, Claude Code |
| **Require approval for each command** | In Claude Desktop, asks the member before Claude uses its shell tool. When this is off, commands [can run without asking](/docs/government/security/security-and-data-handling#approvals-and-auto-mode). | Off | Claude Desktop, Claude Code |
| **Terminal panel tools** | Lets Claude run commands in the Code tab's Terminal panel in Claude Desktop. These commands [run as the user outside of Claude's sandbox](/docs/government/security/security-and-data-handling#code-in-claude-desktop). Turning off **Shell commands** turns these tools off as well. On macOS and Linux, Claude Desktop 4.23118.0 or later lets Claude only read the panel in local sessions wherever **Allowed network hosts** or **Allowed workspace folders** restricts access. | On | Claude Desktop |
| **Bypass-permissions mode** | Whether members can use the mode that skips permission prompts: bypass-permissions mode in Claude Code, **Skip all permissions** in Claude for Microsoft 365. | **Blocked** | Claude Code where your agency has its [section](#claude-code), Claude Desktop 1.46388.1 or later, Claude for Microsoft 365 where it has the [**Microsoft 365 features**](#microsoft-365-features) card |
| **Auto mode** | Whether members can switch to [Auto mode](https://code.claude.com/docs/en/permission-modes). [Approvals and Auto mode](/docs/government/security/security-and-data-handling#approvals-and-auto-mode) says which sessions start in it. | **Blocked** | Claude Code, Claude Desktop |

* **Member-added connectors**: in Claude Desktop it also governs connectors delivered inside plugins. A plugin's connector can connect only under **Any connector** or when listed under **Only these**, by server URL in Chat and Cowork.
* **Member-added connectors** and **Auto mode** take effect once your agency has the [**Claude Code**](#claude-code) section.

## Compliance and telemetry

These settings cover usage telemetry export to your own collector and Claude Desktop updates.

| Setting | What it does | Default | Applies to |
| - | - | - | - |
| [**Telemetry endpoint**](#telemetry-endpoint) | The base address of your [OpenTelemetry](https://opentelemetry.io/) collector, such as `https://otel-collector.example.gov:4318`. Each product adds its own paths and sends OTLP over HTTP, not gRPC, directly from members' devices, so the collector must be reachable from their networks. | Empty, which turns telemetry off | All products |
| **Telemetry headers** | Headers each product sends with every telemetry request, such as an Authorization header carrying your collector's token. Each member's app receives these headers and sends its telemetry directly, so use a credential that can only send data to your collector. | None | All products |
| **Telemetry content capture** | [Content](/docs/third-party/claude-desktop/telemetry#content-capture) each product adds to the telemetry it sends to your collector: **Prompts**, **Claude's responses**, **Tool inputs**, **Tool results**, and **Full requests and responses**. Captured content goes only to your collector and is never sent to Anthropic. | No content captured | All products |
| **Application event level (Claude Desktop)** | How much of [Claude Desktop's own event log](/docs/third-party/claude-desktop/configuration#otlpdesktoploglevel) is sent to your collector, in addition to usage telemetry: **Off**, **Errors only**, **Warnings and errors**, **Informational**, or **Debug**. | **Errors only** | Claude Desktop |
| **Telemetry resource attributes** | Labels added to every telemetry record each product sends, such as your agency or environment name, so your collector can tell where each record comes from. | Not set | All products |
| **Telemetry traces** (beta) | Adds [traces](/docs/third-party/claude-desktop/telemetry#traces-beta), so that the events of one request can be followed together. Traces carry message and tool content only for the categories selected in **Telemetry content capture**. | Off | All products; Claude Desktop 1.22209.0 or later |
| **Block automatic updates** | Stops Claude Desktop from downloading and installing updates automatically. Turn this on only if your organization distributes Claude Desktop updates itself. For devices where no member is signed in, and for Linux, see [Automatic updates](/docs/government/deploy-desktop/configure#automatic-updates). | Off | Claude Desktop on macOS and Windows |
| **Check for updates on releases.claude.com** | Makes Claude Desktop [check for updates on `releases.claude.com`](/docs/third-party/claude-desktop/configuration#updateviaupdateshost) instead of `api.anthropic.com`. If your network blocks `api.anthropic.com` and you leave automatic updates on, turn this on and allow `releases.claude.com` for the check and `downloads.claude.ai` for new versions. | Off | Claude Desktop 1.26832.0 or later |
| **Restart deadline for updates** | How long a downloaded update can wait before Claude Desktop restarts to install it, from 1 to 72 hours. | [Claude Desktop's default](/docs/third-party/claude-desktop/configuration#autoupdaterenforcementhours) | Claude Desktop |
| **Restart deadline for configuration changes** | How long a member can put off restarting Claude Desktop after the app detects a configuration change, from 0 to 336 hours (14 days). | [Claude Desktop's default](/docs/third-party/claude-desktop/configuration#relaunchenforcementhours) | Claude Desktop 1.40609.0 or later |

* **Telemetry headers**: the headers you enter replace all of the saved ones when you save, so enter every header again when you add or change one.
* **Telemetry content capture**: **Tool results** adds tool output only while **Telemetry traces** is on. **Full requests and responses** can carry tool output with traces on or off.
* **Application event level (Claude Desktop)**: at **Informational** and **Debug**, the application events also include each conversation's title, and the title text is sent only when **Prompts** is selected in **Telemetry content capture**.
* **Telemetry resource attributes**: a list set at an organization or group replaces the inherited list, so repeat any attributes that should still apply.

### Telemetry endpoint

Once a member has signed in and the app has loaded their configuration from Claude for Government, it takes its telemetry settings from that configuration alone and ignores any set on the device itself. Claude Desktop keeps working when the collector refuses requests or cannot be reached, and members see no error. For what the collector must accept, and how to confirm that telemetry is arriving, see [Set up the export](/docs/third-party/claude-desktop/telemetry-export#set-up-the-export). For Claude for Microsoft 365, the collector must also accept [cross-origin requests from your Claude for Government host](/docs/government/deploy-microsoft-365/configure#before-you-begin).

To send a credential to your collector, enter it in [**Telemetry headers**](#telemetry-headers). Claude for Government does not deliver `otlpHeadersHelper` or `otlpAuthMode`, the keys that [Set up the export](/docs/third-party/claude-desktop/telemetry-export#set-up-the-export) lists for a credential.

Each record [identifies the member](/docs/third-party/claude-desktop/telemetry-export#user-attribution). See what [Claude Desktop](/docs/cowork/monitoring#events), [Claude for Microsoft 365](/docs/office-agents/opentelemetry#what-the-collector-receives), and [Claude Code](https://code.claude.com/docs/en/monitoring-usage) send.

## Admin Console

Only tenant administrators can change **Let organizations manage their own seat tiers** and **Compliance API**, which are read-only for organization owners.

| Setting | What it does | Default | Applies to |
| - | - | - | - |
| **Let organizations manage their own seat tiers** | Lets organization owners create and edit self-managed seat tiers on the [Tiers](/docs/government/org-admin/seat-tiers) page, in addition to the Anthropic-managed ones. When it is off, the **Reset usage limits** action on the [Users](/docs/government/org-admin/users) page is also unavailable. | On | Admin Console |
| **Compliance API** | Controls whether the [Compliance API](/docs/government/org-admin/compliance-api) is available. When this is off, requests are refused and existing keys stay listed so you can revoke them. | On | Admin Console |
| **Organization Analytics connector** | Makes the Organization Analytics connector available to organization owners in Claude Desktop. When this is off, requests to it are refused. | Off | Claude Desktop |
| **Analytics API** | Controls whether the [Analytics API](/docs/government/org-admin/analytics-api) is available to an organization's keys. When this is off, their requests are refused and existing keys stay listed so you can revoke them. Saving this as off for an organization can also [exclude it from tenant usage keys](/docs/government/tenant-admin/usage-keys#organizations-that-a-tenant-usage-key-reads). | Off | Admin Console |
| **Tenant usage keys** | Lets tenant administrators create [keys that read usage and estimated cost across organizations](/docs/government/tenant-admin/usage-keys). Saving this as off for an organization [excludes it from what the keys read](/docs/government/tenant-admin/usage-keys#organizations-that-a-tenant-usage-key-reads), unless the tenant has locked this on. Turning this off doesn't hide the organization's usage from tenant administrators. | Off | Admin Console |